---
title: SDKs, CLI, and libraries
url: https://platform.claude.com/docs/en/cli-sdks-libraries/overview
description: "Official tools for building with the Claude API: client SDKs, the ant CLI, the Terraform provider, and framework-specific libraries."
---

Anthropic provides four kinds of official tooling for building with the Claude API:

* **CLI:** The `ant` command-line tool for shell scripting and interactive use.
* **Client SDKs:** General-purpose Messages API clients for Python, TypeScript, C#, Go, Java, PHP, Ruby, and Rust (in beta). They also cover [Claude Managed Agents](https://platform.claude.com/docs/en/managed-agents/overview) and most of the [Admin API](https://platform.claude.com/docs/en/manage-claude/admin-api). Each SDK provides idiomatic interfaces, type safety, and built-in support for streaming, retries, error handling, and [OpenTelemetry tracing](https://platform.claude.com/docs/en/manage-claude/opentelemetry/sdk).
* **Terraform provider:** The `anthropics/anthropic` [Terraform provider](https://platform.claude.com/docs/en/cli-sdks-libraries/sdks/terraform) for managing Claude Platform resources, such as workspaces and agents, as code.
* **Libraries and integrations:** Packages and compatibility layers that expose Claude inside another framework’s API surface rather than the Messages API directly.

<Info>
  For the full API specification, see the [API reference](https://platform.claude.com/docs/en/api/overview).
</Info>

## CLI and Terraform

<CardGroup cols={3}>
  <Card title="ant CLI" href="https://platform.claude.com/docs/en/cli-sdks-libraries/cli/quickstart">
    Shell scripting, typed flags, response transforms
  </Card>

  <Card title="Terraform" href="https://platform.claude.com/docs/en/cli-sdks-libraries/sdks/terraform">
    Declarative management of Claude Platform resources
  </Card>
</CardGroup>

## Client SDKs

<CardGroup cols={3}>
  <Card title="Python" href="https://platform.claude.com/docs/en/cli-sdks-libraries/sdks/python">
    Sync and async clients, Pydantic models
  </Card>

  <Card title="TypeScript" href="https://platform.claude.com/docs/en/cli-sdks-libraries/sdks/typescript">
    Node.js, Deno, Bun, and browser support
  </Card>

  <Card title="C#" href="https://platform.claude.com/docs/en/cli-sdks-libraries/sdks/csharp">
    .NET Standard 2.0+, IChatClient integration
  </Card>

  <Card title="Go" href="https://platform.claude.com/docs/en/cli-sdks-libraries/sdks/go">
    Context-based cancellation, functional options
  </Card>

  <Card title="Java" href="https://platform.claude.com/docs/en/cli-sdks-libraries/sdks/java">
    Builder pattern, CompletableFuture async
  </Card>

  <Card title="PHP" href="https://platform.claude.com/docs/en/cli-sdks-libraries/sdks/php">
    Value objects, builder pattern
  </Card>

  <Card title="Ruby" href="https://platform.claude.com/docs/en/cli-sdks-libraries/sdks/ruby">
    Sorbet types, streaming helpers
  </Card>

  <Card title="Rust (beta)" href="https://platform.claude.com/docs/en/cli-sdks-libraries/sdks/rust">
    Async client, typed requests and errors
  </Card>
</CardGroup>

Each major version of a client SDK sends one [API version](https://platform.claude.com/docs/en/api/versioning) by default. To move to a new API version, upgrade to a new major version. For `2026-10-21`, see [Switch to 2026-10-21](https://platform.claude.com/docs/en/api/migration-2026-10-21#upgrade).

## Latest versions

| Tool | Latest version | Package |
| ----- | ----- | ----- |
| ant CLI | `2.24.0` | [`github.com/anthropics/anthropic-cli`](https://github.com/anthropics/anthropic-cli/releases) |
| Python | `2.25.0` | [`anthropic` on PyPI](https://pypi.org/project/anthropic/) |
| TypeScript | `1.25.0` | [`@anthropic-ai/sdk`](https://www.npmjs.com/package/@anthropic-ai/sdk) |
| C# | `13.25.0` | [`Anthropic`](https://www.nuget.org/packages/Anthropic) |
| Go | `2.27.0` | [`github.com/anthropics/anthropic-sdk-go/v2`](https://pkg.go.dev/github.com/anthropics/anthropic-sdk-go/v2) |
| Java | `3.27.0` | [`com.anthropic:anthropic-java`](https://central.sonatype.com/artifact/com.anthropic/anthropic-java) |
| PHP | `1.25.0` | [`anthropic-ai/sdk`](https://packagist.org/packages/anthropic-ai/sdk) |
| Ruby | `2.25.0` | [`anthropic` on RubyGems](https://rubygems.org/gems/anthropic) |
| Rust | `0.5.0` | [`anthropic` on crates.io](https://crates.io/crates/anthropic) |

The same versions are available as JSON at `https://platform.claude.com/docs/sdk-versions.json`.

## Libraries and integrations

Libraries and integrations expose Claude through another framework’s API surface. They are not general-purpose Messages API clients.

<CardGroup cols={3}>
  <Card title="Apple Foundation Models" href="https://platform.claude.com/docs/en/cli-sdks-libraries/libraries/apple-foundation-models">
    Swift package for Apple’s `LanguageModelSession` API
  </Card>

  <Card title="OpenAI SDK compatibility" href="https://platform.claude.com/docs/en/cli-sdks-libraries/libraries/openai-sdk">
    Use Claude through the OpenAI SDK surface
  </Card>
</CardGroup>

## Building agents or using Claude Code?

The CLI, client SDKs, and libraries are for calling the Claude API yourself. You send each request and handle each response. Claude Code, the Claude Agent SDK, and Claude Managed Agents work at a higher level, providing the agent loop, tool execution, and runtime.

<CardGroup cols={3}>
  <Card title="Claude Code" href="https://code.claude.com/docs/en/overview">
    Agentic coding tool for delegating coding tasks to Claude
  </Card>

  <Card title="Claude Agent SDK" href="https://code.claude.com/docs/en/agent-sdk/overview">
    Build agents that run in a process you operate
  </Card>

  <Card title="Claude Managed Agents" href="https://platform.claude.com/docs/en/managed-agents/overview">
    Run agents in Anthropic’s managed infrastructure
  </Card>
</CardGroup>
