---
title: SDK middleware
url: https://platform.claude.com/docs/en/cli-sdks-libraries/middleware
description: Intercept and modify the SDK's requests and responses.
featureMetadata:
  supportedModels:
    - claude-fable-5-2
    - claude-mythos-5-2
    - claude-fable-5-1
    - claude-mythos-5-1
    - claude-fable-5
    - claude-mythos-5
    - claude-mythos-preview
    - claude-opus-5-6
    - claude-opus-5-5
    - claude-opus-5
    - claude-sonnet-5-6
    - claude-sonnet-5-5
    - claude-sonnet-5
    - claude-haiku-5-5
    - claude-haiku-4-5-20251001
    - claude-opus-4-8
    - claude-opus-4-7
    - claude-opus-4-6
    - claude-sonnet-4-6
    - claude-opus-4-5-20251101
  supportedPlatforms:
    Claude API: stable
    Amazon Bedrock: stable
    Amazon Bedrock (bedrock-runtime): stable
    Claude Platform on AWS: stable
    Claude Models on Google Cloud (Anthropic managed): stable
    Claude Models on Google Cloud (Google managed): stable
    Microsoft Foundry: stable
---

The Anthropic SDK provides a middleware (or interceptor) hook. The hook runs your code before the HTTP client sends a request and after the HTTP client receives the response. Use middleware for cross-cutting concerns such as logging, custom retries, request annotation, and a [fallback model](https://platform.claude.com/docs/en/cli-sdks-libraries/middleware#built-in-middleware) for declined requests.

```mermaid
sequenceDiagram
    accTitle: How a request and its response pass through middleware
    accDescr: Your code calls the SDK. On each attempt, including each automatic retry, the SDK passes the request to Middleware A. Middleware A forwards the request to Middleware B. Middleware B forwards the request to the HTTP client. The response returns from the HTTP client through Middleware B and then Middleware A to the SDK. After the last attempt, the SDK returns the result to your code.
    autonumber
    participant App as Your code
    participant SDK as SDK
    participant M1 as Middleware A
    participant M2 as Middleware B
    participant HTTP as HTTP client
    App->>SDK: API call
    loop Each attempt, including retries
        SDK->>M1: request
        M1->>M2: request
        M2->>HTTP: request
        HTTP-->>M2: response
        M2-->>M1: response
        M1-->>SDK: response
    end
    SDK-->>App: result
```

Each middleware can inspect or replace the request on the way out and the response on the way back.

Middleware runs on each attempt to send a request, so each of the SDK’s automatic retries passes through every middleware again. As a result, middleware that logs or times a request does so once for each attempt.

## Registering middleware

You can write each middleware as a function. The function’s parameters include the outgoing request and the next handler. The next handler is the next middleware. For the last middleware, the next handler sends the request with the HTTP client.

Call `call_next(request)` (typescript: `next(request)`; csharp: `next(request, cancellationToken)`; go: `next(req)`; java: `nextClient.execute(request, requestOptions)`; php: `$next($request)`; ruby: `call_next.call(request)`; rust: `next.run(request)`) to forward the request to the next handler. Return that call’s response or a replacement for it. Anything before that call runs on the way out; anything after that call runs on the way back.

<CodeGroup exclude="shell">
  <CodeGroupItem language="cURL">
    Middleware is a feature of the [Anthropic SDK](https://platform.claude.com/docs/en/cli-sdks-libraries/overview). Raw HTTP requests have no equivalent.
  </CodeGroupItem>

  <CodeGroupItem language="CLI">
    Middleware is a feature of the [Anthropic SDK](https://platform.claude.com/docs/en/cli-sdks-libraries/overview). The CLI has no equivalent.
  </CodeGroupItem>

  ```python Python
  from typing import Any

  from anthropic import Anthropic, APIRequest, APIResponse, CallNext


  def logging_middleware(request: APIRequest, call_next: CallNext) -> APIResponse[Any]:
      # Before the request
      print(f"-> {request.method} {request.url}")

      # Forward the request to the next handler
      response = call_next(request)

      # After the request
      print(f"<- {response.status_code}")

      return response


  # AsyncAnthropic accepts only async middleware. Declare the function with async def,
  # await call_next(request), and use the AsyncCallNext and AsyncAPIResponse types.
  client = Anthropic(middleware=[logging_middleware])
  ```

  ```typescript TypeScript
  import type { Middleware } from "@anthropic-ai/sdk";

  const loggingMiddleware: Middleware = async (request, next) => {
    // Before the request
    console.log("->", request.method, request.url);

    // Forward the request to the next handler
    const response = await next(request);

    // After the request
    console.log("<-", response.status);

    return response;
  };

  const client = new Anthropic({ middleware: [loggingMiddleware] });
  ```

  ```csharp C#
  using Anthropic.Core;

  AnthropicClient client = new()
  {
      Handlers =
      [
          Handler.Create(async (request, next, cancellationToken) =>
          {
              // Before the request
              Console.WriteLine($"Sending {request.Method} {request.RequestUri}");

              // Forward the request to the next handler
              var response = await next(request, cancellationToken);

              // After the request
              Console.WriteLine($"Received {(int)response.StatusCode}");

              return response;
          }),
      ],
  };
  ```

  ```go Go
  client := anthropic.NewClient(
  	// option.WithProfile(), option.WithConfig(), and option.WithFederationTokenProvider()
  	// can send a request again with a new token after a 401 response. As an exception,
  	// middleware registered before that option doesn't run on that attempt.
  	option.WithMiddleware(func(req *http.Request, next option.MiddlewareNext) (*http.Response, error) {
  		// Before the request
  		start := time.Now()
  		slog.Info("sending request", "method", req.Method, "url", req.URL)

  		// Forward the request to the next handler
  		res, err := next(req)
  		if err != nil {
  			return nil, err
  		}

  		// After the request
  		slog.Info("received response", "status", res.StatusCode, "duration", time.Since(start))

  		return res, nil
  	}),
  )
  ```

  ```java Java
  import com.anthropic.core.http.HttpResponse;
  import com.anthropic.core.http.Interceptor;

  void main() {
      AnthropicClient client = AnthropicOkHttpClient.builder()
          .fromEnv()
          // A syncOnly() interceptor makes asynchronous calls, such as calls through
          // client.async(), fail. An asyncOnly() interceptor makes synchronous calls fail.
          // In asyncOnly(), call nextClient.executeAsync(request, requestOptions).
          .addInterceptor(Interceptor.syncOnly((nextClient, request, requestOptions) -> {
              // Before the request
              IO.println(request.method() + " /" + String.join("/", request.pathSegments()));

              // Forward the request to the next handler
              HttpResponse response = nextClient.execute(request, requestOptions);

              // After the request
              IO.println(response.statusCode());

              return response;
          }))
          .build();
  }
  ```

  <CodeGroupItem>
    ```php PHP
    use Psr\Http\Message\RequestInterface;
    use Psr\Http\Message\ResponseInterface;

    $loggingMiddleware = function (RequestInterface $request, callable $next): ResponseInterface {
        // Before the request
        error_log("-> {$request->getMethod()} {$request->getUri()}");

        // Forward the request to the next handler
        $response = $next($request);

        // After the request
        error_log("<- {$response->getStatusCode()}");

        return $response;
    };

    $client = new Client(requestOptions: ['middleware' => [$loggingMiddleware]]);
    ```

    For middleware classes, the request options argument, and how middleware interacts with retries, errors, and request signing, see [Middleware in the PHP SDK](https://platform.claude.com/docs/en/cli-sdks-libraries/sdks/php#middleware).
  </CodeGroupItem>

  ```ruby Ruby
  logging_middleware = lambda do |request, call_next|
    # Before the request
    puts "-> #{request.method.upcase} #{request.url}"

    # Forward the request to the next handler
    response = call_next.call(request)

    # After the request
    puts "<- #{response.status}"

    response
  end

  client = Anthropic::Client.new(middleware: [logging_middleware])
  ```

  ```rust Rust
  use anthropic::{ClientBuilder, middleware};

  #[tokio::main]
  async fn main() -> anthropic::Result<()> {
      let logging = middleware::from_fn(async |request, next| {
          // Before the request
          println!("-> {} {}", request.method(), request.uri());

          // Forward the request to the next handler
          let response = next.run(request).await?;

          // After the request
          println!("<- {}", response.status());

          Ok(response)
      });

      let client = ClientBuilder::from_env().middleware(logging).build()?;
      Ok(())
  }
  ```
</CodeGroup>

To register more than one middleware, pass all the middleware when you create the client (for example, `middleware=[first, second]` (typescript, ruby: `middleware: [first, second]`; csharp: `Handlers = [first, second]`; go: `option.WithMiddleware(first, second)`; java: `.addInterceptor(first).addInterceptor(second)`; php: `'middleware' => [$first, $second]`; rust: `.middleware(first).middleware(second)`)).

### Adding middleware for one request

You can add middleware to one request without changing the client. In this example, the client has a logging middleware. One request also runs a timing middleware, and other requests run only the logging middleware.

<CodeGroup exclude="shell">
  <CodeGroupItem language="cURL">
    Middleware is a feature of the [Anthropic SDK](https://platform.claude.com/docs/en/cli-sdks-libraries/overview). Raw HTTP requests have no equivalent.
  </CodeGroupItem>

  <CodeGroupItem language="CLI">
    Middleware is a feature of the [Anthropic SDK](https://platform.claude.com/docs/en/cli-sdks-libraries/overview). The CLI has no equivalent.
  </CodeGroupItem>

  ```python Python
  client = Anthropic(middleware=[logging_middleware])

  # with_middleware() returns a copy of the client. To add more than one middleware,
  # pass each as its own argument: with_middleware(first, second).
  # In the copy, the client's middleware comes first, and the added middleware comes last.
  # The copy shares the client's HTTP client, so don't close the copy.
  message = client.with_middleware(timing_middleware).messages.create(
      model="claude-opus-5-6",
      max_tokens=1024,
      messages=[{"role": "user", "content": "Hello, Claude"}],
  )
  ```

  ```typescript TypeScript
  const client = new Anthropic({ middleware: [loggingMiddleware] });

  // For this request, the SDK adds timingMiddleware to the end of the client's
  // middleware list. The SDK doesn't replace the client's middleware.
  const message = await client.messages.create(
    {
      model: "claude-opus-5-6",
      max_tokens: 1024,
      messages: [{ role: "user", content: "Hello, Claude" }]
    },
    { middleware: [timingMiddleware] }
  );
  ```

  <CodeGroupItem>
    To add a handler for one request in C#, set a new list of handlers on a copy of the client. `WithOptions()` returns the copy, and setting `Handlers` in the `WithOptions()` call replaces the whole list. The handlers run in the order of the new list.

    ```csharp C#
    AnthropicClient client = new() { Handlers = [CreateLoggingHandler()] };

    var message = await client
        .WithOptions(options =>
            options with { Handlers = [CreateLoggingHandler(), CreateTimingHandler()] }
        )
        .Messages.Create(new MessageCreateParams
        {
            Model = Model.ClaudeOpus5_6,
            MaxTokens = 1024,
            Messages = [new UserMessageParam { Content = "Hello, Claude" }],
        });
    ```

    Create a new instance of each handler. Don’t reuse the client’s handler instances (for example, `[.. options.Handlers, extra]`). Reusing an instance causes an exception immediately or on a later request.

    The copy shares the client’s `HttpClient`, so don’t call `Dispose()` on the copy.
  </CodeGroupItem>

  <CodeGroupItem>
    ```go Go
    client := anthropic.NewClient(option.WithMiddleware(loggingMiddleware))

    // For this request, the SDK adds timingMiddleware to the end of the client's
    // middleware list. The SDK doesn't replace the client's middleware.
    message, err := client.Messages.New(context.TODO(), anthropic.MessageNewParams{
    	Model:     anthropic.ModelClaudeOpus5_6,
    	MaxTokens: 1024,
    	Messages: []anthropic.MessageParam{
    		anthropic.NewUserMessage(anthropic.NewTextBlock("Hello, Claude")),
    	},
    }, option.WithMiddleware(timingMiddleware))
    if err != nil {
    	panic(err)
    }
    ```

    If you use the Go SDK’s `bedrock`, `vertex`, or `aws` package, the SDK prepares the request for that package’s platform before the added middleware runs. The added middleware sees the prepared request, which can differ from the original request. The `bedrock` and `vertex` packages can change the request’s URL and body. The `aws` package doesn’t change the URL or body. Code examples in this documentation import the `aws` package as `anthropicaws`, and the following paragraphs use that name.

    The `bedrock` and `anthropicaws` packages also sign the request with AWS Signature Version 4. Each package computes the signature from the request, so don’t change a signed request. These packages don’t sign the request if you authenticate with an API key.

    To change the request, register the middleware on the client. If you pass an option from the `bedrock` or `vertex` package to `anthropic.NewClient()`, put `option.WithMiddleware()` before that option. `bedrock.NewMantleClient()` and `anthropicaws.NewClient()` accept `option.WithMiddleware()` in any position.

    The [refusal-fallback middleware](https://platform.claude.com/docs/en/cli-sdks-libraries/middleware#built-in-middleware) needs the original request, so register it on the client in the same way.
  </CodeGroupItem>

  ```java Java
  AnthropicClient client = AnthropicOkHttpClient.builder()
      .fromEnv()
      .addInterceptor(loggingInterceptor)
      .build();

  MessageCreateParams params = MessageCreateParams.builder()
      .model(Model.CLAUDE_OPUS_5_6)
      .maxTokens(1024)
      .addUserMessage("Hello, Claude")
      .build();

  // withOptions() returns a copy of the client with the client's interceptors.
  // The copy shares the client's HTTP client, so don't close the copy.
  // addInterceptor() puts timingInterceptor last in the copy's interceptor list.
  Message message = client
      .withOptions(options -> options.addInterceptor(timingInterceptor))
      .messages()
      .create(params);
  ```

  ```php PHP
  $client = new Client(requestOptions: ['middleware' => [$loggingMiddleware]]);

  // For this request, the SDK adds $timingMiddleware to the end of the client's
  // middleware list. The SDK doesn't replace the client's middleware.
  $message = $client->messages->create(
      maxTokens: 1024,
      messages: [['role' => 'user', 'content' => 'Hello, Claude']],
      model: Model::CLAUDE_OPUS_5_6,
      requestOptions: ['middleware' => [$timingMiddleware]],
  );
  ```

  ```ruby Ruby
  client = Anthropic::Client.new(middleware: [logging_middleware])

  # For this request, the SDK adds timing_middleware to the end of the client's
  # middleware list. The SDK doesn't replace the client's middleware.
  message = client.messages.create(
    model: Anthropic::Model::CLAUDE_OPUS_5_6,
    max_tokens: 1024,
    messages: [{ role: "user", content: "Hello, Claude" }],
    request_options: { middleware: [timing_middleware] }
  )
  ```

  ```rust Rust
  let client = ClientBuilder::from_env().middleware(logging).build()?;

  let question = MessageParam::user("Hello, Claude");
  let params = MessageCreateParams::builder()
      .model(Model::ClaudeOpus5_6)
      .max_tokens(1024)
      .messages([question])
      .build();

  // For this request, the SDK adds `timing` to the end of the client's middleware
  // list. The SDK doesn't replace the client's middleware.
  let message = client.messages().create(params).middleware(timing).await?;
  ```
</CodeGroup>

## Middleware ordering

Middleware runs in the order in which you register it, and each middleware wraps the next middleware. The first middleware’s “before” code runs first, and that middleware’s “after” code runs last.

For example, register a logging middleware first and a timing middleware second. The logging middleware wraps the timing middleware, and the code runs in this order:

1. The logging middleware’s “before” code.
2. The timing middleware’s “before” code.
3. The timing middleware’s “after” code.
4. The logging middleware’s “after” code.

When you add middleware for one request, every SDK except the C# SDK puts the added middleware after the client’s middleware. As a result, the client’s middleware wraps the added middleware. In the C# SDK, you set a whole new list of handlers for that request. The handlers run in the order of that list. In the example under [Adding middleware for one request](https://platform.claude.com/docs/en/cli-sdks-libraries/middleware#adding-middleware-for-one-request), the logging middleware wraps the timing middleware. The code runs in the order of steps 1 to 4.

## Replacing the HTTP client

You can replace the HTTP client by setting `http_client` (typescript: `fetch`; csharp: `HttpClient`; go: `option.WithHTTPClient()`; java: `ClientOptions.builder().httpClient()`; php: `requestOptions: ['transporter' => $httpClient]`) when you create the client unless you use the Ruby SDK. In the Ruby SDK, `Anthropic::Client.new` takes a `proxy` option.

The [Python SDK](https://platform.claude.com/docs/en/cli-sdks-libraries/sdks/python#configuring-the-http-client), [TypeScript SDK](https://platform.claude.com/docs/en/cli-sdks-libraries/sdks/typescript#customizing-the-fetch-client), and [Java SDK](https://platform.claude.com/docs/en/cli-sdks-libraries/sdks/java#http-client-customization) pages give the details for those SDKs.

A custom HTTP client doesn’t bypass middleware. A request reaches the HTTP client after all middleware has run its “before” code.

## Built-in middleware

The SDK includes a refusal-fallback middleware. When Claude declines a request sent through `client.beta.messages` (csharp, go: `client.Beta.Messages`; java: `client.beta().messages()`; php: `$client->beta->messages`) (`stop_reason: "refusal"`), this middleware automatically sends the request again to a fallback model. That second request passes through only the middleware registered after the refusal-fallback middleware. On a streaming request, the refusal-fallback middleware can return a refusal to your code without sending the request again, even when a fallback model remains. The refusal-fallback middleware runs only if you register it.

[Refusals and fallback](https://platform.claude.com/docs/en/build-with-claude/refusals-and-fallback) lists the models whose safety classifiers can decline requests. [Client-side fallback](https://platform.claude.com/docs/en/build-with-claude/refusals-and-fallback/client-side-fallback) covers setup and gives examples for each language.

## Availability

SDK middleware is available or in beta, depending on the API.

### API support

* **[Managed Agents](https://platform.claude.com/docs/en/managed-agents/overview)**: Runs on your SDK client’s calls to the Managed Agents API. It does not see the model calls the agent makes inside its loop.

#### Claude API, [Claude Platform on AWS](https://platform.claude.com/docs/en/build-with-claude/claude-platform-on-aws), [Claude Models on Google Cloud (Anthropic managed)](https://platform.claude.com/docs/en/build-with-claude/claude-models-on-google-cloud/anthropic-managed)

| API | Status | Models |
| ----- | ----- | ----- |
| [Messages API](https://platform.claude.com/docs/en/build-with-claude/working-with-messages) | Available | [All models](https://platform.claude.com/docs/en/models/overview) |
| [Managed Agents](https://platform.claude.com/docs/en/managed-agents/overview) | Beta | All models |

#### [Amazon Bedrock](https://platform.claude.com/docs/en/build-with-claude/claude-in-amazon-bedrock), [Amazon Bedrock (bedrock-runtime)](https://platform.claude.com/docs/en/build-with-claude/claude-on-amazon-bedrock-legacy), [Claude Models on Google Cloud (Google managed)](https://platform.claude.com/docs/en/build-with-claude/claude-models-on-google-cloud/google-managed), [Microsoft Foundry](https://platform.claude.com/docs/en/build-with-claude/claude-in-microsoft-foundry)

| API | Status | Models |
| ----- | ----- | ----- |
| [Messages API](https://platform.claude.com/docs/en/build-with-claude/working-with-messages) | Available | All models |